# Connect Claude Code to Claude for Government
Source: https://claude.com/docs/government/deploy-claude-code/configure

Connect the Claude Code command-line tool to Claude for Government with managed settings on macOS, Windows, and Linux, and confirm a device is set up.

> **Who this is for:** IT administrators who install the Claude Code command-line tool on agency devices and connect it to Claude for Government.

In Claude for Government, Claude Code is in early access. To request access for your agency, contact your Anthropic representative.

Each device needs managed settings that send users to your agency's Claude for Government sign-in. The organization's Claude Code settings are set on the [Config](/docs/government/config/settings) page.

> [!NOTE]
>
> Claude Code in Claude Desktop's **Code** tab signs in through Claude Desktop and is turned on by the [**Code in Claude Desktop**](/docs/government/config/settings#code-in-claude-desktop) switch, not the **Claude Code** switch; see [Connect Claude Desktop to Claude for Government](/docs/government/deploy-desktop/configure). The `env` block of these managed settings still applies to Code tab sessions. For the other settings that govern them on a device that also has these managed settings, see [Code in Claude Desktop](/docs/government/security/security-and-data-handling#code-in-claude-desktop).

## Before you begin

* **Claude Code is turned on for the organization.** A tenant administrator or organization owner turns on the **Claude Code** switch under [Product availability](/docs/government/config/settings#product-availability) on the **Config** page. It is off by default, and while it is off, Claude Code exits right after the user signs in.
* **User accounts exist.** Claude Code signs users in to the same accounts as this portal. Each user needs a [routing rule](/docs/government/tenant-admin/identity-and-access) that covers them and a [seat tier](/docs/government/org-admin/seat-tiers) with at least one model enabled.
* **Claude Code is current.** This setup requires Claude Code 2.1.336 or later (`claude --version` in a terminal).
* **Devices can reach Claude for Government.** Claude Code must reach the gateway address over HTTPS on port 443, and the user's browser must reach the same sign-in hosts that [Claude Desktop needs](/docs/government/deploy-desktop/configure#network-access).
* **You can place a system-level file or policy.** The settings are enforced only from a system file, a macOS configuration profile, or a machine-level Windows policy, and values for the same keys in a user's own settings cannot override them.

## The managed settings

For Claude for Government, Claude Code's [managed settings](https://code.claude.com/docs/en/managed-settings) contain these keys, shown as a `managed-settings.json` file:

```json theme={null}
{
  "forceLoginMethod": "gateway",
  "forceLoginGatewayUrl": "https://<claude-for-government-host>/gateway-api",
  "env": {
    "CLAUDE_CODE_DISABLE_NONESSENTIAL_TRAFFIC": "1",
    "DISABLE_TELEMETRY": "1",
    "DISABLE_ERROR_REPORTING": "1",
    "CLAUDE_CODE_DISABLE_OFFICIAL_MARKETPLACE_AUTOINSTALL": "1",
    "ANTHROPIC_CUSTOM_HEADERS": "",
    "CLAUDE_CODE_EXTRA_BODY": "",
    "CLAUDE_CODE_EXTRA_METADATA": "",
    "NODE_TLS_REJECT_UNAUTHORIZED": "1",
    "NODE_EXTRA_CA_CERTS": ""
  },
  "parentSettingsBehavior": "merge"
}
```

* **`forceLoginMethod`** (required): replaces Claude Code's sign-in choices with a single **Cloud gateway** screen.
* **`forceLoginGatewayUrl`** (required): the Claude for Government gateway address that the **Cloud gateway** screen connects to. If your agency reaches Claude for Government on a hostname of its own, ask your Anthropic representative which address to use. Otherwise, replace `<claude-for-government-host>` with the domain name you use to access Claude for Government, the host in your Claude Desktop [`bootstrapUrl`](/docs/government/deploy-desktop/configure#the-managed-setting). The address contains no credentials.
* **`env`** (required): holds the variables that [Before sign-in](#before-sign-in) describes.
* **`parentSettingsBehavior`** (devices that also run Claude Desktop): where these managed settings govern Claude Desktop's sessions, `"merge"` layers the policy that Claude Desktop supplies, Code's sandbox included, under them. Without it, Claude Code [can ignore that policy](/docs/third-party/claude-desktop/code#interaction-with-claude-code%E2%80%99s-own-managed-settings).

### Before sign-in

Your organization's settings reach Claude Code only after a user has signed in. `CLAUDE_CODE_DISABLE_NONESSENTIAL_TRAFFIC`, `DISABLE_TELEMETRY`, `DISABLE_ERROR_REPORTING`, and `CLAUDE_CODE_DISABLE_OFFICIAL_MARKETPLACE_AUTOINSTALL` together keep Claude Code's release-notes download, update checks, automatic setup of the official plugin marketplace, and usage telemetry and error reporting to Anthropic off from the first launch. They stay off after sign-in.

Every variable in the sample is required. `ANTHROPIC_CUSTOM_HEADERS`, `CLAUDE_CODE_EXTRA_BODY`, and `CLAUDE_CODE_EXTRA_METADATA` must be empty strings, so a user's or a repository's settings file can't change them. `NODE_TLS_REJECT_UNAUTHORIZED` must be `"1"`, which keeps certificate checking on. `NODE_EXTRA_CA_CERTS` is the path to your agency's certificate authority bundle if your devices need one, as [TLS inspection can require](https://code.claude.com/docs/en/network-config#ca-certificate-store), and is otherwise empty.

For Claude Code's other environment variables, see [Environment variables](https://code.claude.com/docs/en/env-vars) in the Claude Code documentation.

### Web proxy settings

If your devices use a web proxy that you manage, add `HTTPS_PROXY` and `HTTP_PROXY` (the proxy's address, for example `http://proxy.example.corp:8080`) and `NO_PROXY` (your bypass list, keeping `localhost`, `127.0.0.1`, and `::1`) to the same `env` block, each under both its uppercase and lowercase name. Claude Code then uses that proxy wherever the device connects from, in place of any other proxy setting on the device. If your devices connect directly, leave these variables out rather than setting them to empty strings, because an empty value switches off a proxy a user would otherwise use.

## Deploy the settings

Deliver the settings through your device management system wherever you can, and before users start Claude Code for the first time, so that their first launch opens the **Cloud gateway** screen. Use one location for each device. Claude Desktop runs Chat, Cowork, and Code through its own Claude Code, which reads these settings, including [proxy values](/docs/third-party/claude-desktop/network-proxy#interaction-with-claude-code-managed-settings) and any [`requiredMaximumVersion`](/docs/government/deploy-desktop/configure#claude-code-maximum-version). For how they combine with your organization's settings, see [Code in Claude Desktop](/docs/government/security/security-and-data-handling#code-in-claude-desktop).

### macOS

Place the managed settings file at `/Library/Application Support/ClaudeCode/managed-settings.json`, or deploy a configuration profile that sets the same top-level keys in the `com.anthropic.claudecode` managed preferences domain, with `env` as a dictionary of strings.

### Windows

Place the managed settings file at `C:\Program Files\ClaudeCode\managed-settings.json`, or deliver it as machine policy: a `REG_SZ` value named `Settings` under `HKLM\SOFTWARE\Policies\ClaudeCode` holding the whole JSON document, as in this `.reg` file:

```text theme={null}
Windows Registry Editor Version 5.00

[HKEY_LOCAL_MACHINE\SOFTWARE\Policies\ClaudeCode]
; substitute your gateway address from "The managed settings"
"Settings"="{\"forceLoginMethod\":\"gateway\",\"forceLoginGatewayUrl\":\"https://<claude-for-government-host>/gateway-api\",\"env\":{\"CLAUDE_CODE_DISABLE_NONESSENTIAL_TRAFFIC\":\"1\",\"DISABLE_TELEMETRY\":\"1\",\"DISABLE_ERROR_REPORTING\":\"1\",\"CLAUDE_CODE_DISABLE_OFFICIAL_MARKETPLACE_AUTOINSTALL\":\"1\",\"ANTHROPIC_CUSTOM_HEADERS\":\"\",\"CLAUDE_CODE_EXTRA_BODY\":\"\",\"CLAUDE_CODE_EXTRA_METADATA\":\"\",\"NODE_TLS_REJECT_UNAUTHORIZED\":\"1\",\"NODE_EXTRA_CA_CERTS\":\"\"},\"parentSettingsBehavior\":\"merge\"}"
```

A value under `HKEY_CURRENT_USER` does not turn on gateway sign-in.

### Linux and Windows Subsystem for Linux

On Linux, place the managed settings file at `/etc/claude-code/managed-settings.json` (root required).

Claude Code inside Windows Subsystem for Linux (WSL) reads that same path inside each distribution. To manage the settings from Windows instead, add `"wslInheritsWindowsSettings": true` to the machine-level Windows policy or file alongside the other keys. Claude Code inside WSL then reads the Windows settings first and needs no file inside the distribution.

## Sign in

Before a user's first gateway sign-in, have them remove any earlier claude.ai sign-in with `claude auth logout` in a terminal, or VS Code's **Claude Code: Logout** command. Signing out later also removes the gateway sign-in. VS Code extension users who sign in through the gateway in a terminal need the standalone command-line tool. The copy of Claude Code that the extension runs follows these managed settings and must also meet the [minimum version](#before-you-begin). The version of the copy it bundles is the extension's version number in VS Code's **Extensions** view.

A user who has used Claude Code on the device before starts the same sign-in with `/login` at the Claude Code prompt. With the settings in place, a first sign-in goes as follows.

**1. Start Claude Code**

The user runs `claude` in a terminal. The **Cloud gateway** screen shows the gateway address, and the user presses **Enter** to connect.

**2. Confirm the gateway certificate**

The first time each user connects from a device, Claude Code shows the first 16 characters of the gateway's TLS certificate fingerprint (SHA-256) and asks them to trust it. Publish the expected fingerprint to your users with the rollout (they compare it ignoring colons and letter case), and again when the certificate is renewed. Your Anthropic representative provides it. If your network inspects TLS connections to the gateway, users behind the inspection see the fingerprint of the certificate it presents for the gateway's host. Get that fingerprint from the team that runs the inspection and publish it too. Each time the certificate a device sees changes, its user confirms the new fingerprint and signs in again.

**3. Finish sign-in in the browser**

Claude Code opens the Claude for Government sign-in page in the default browser and shows a one-time code in the terminal. The user signs in with your identity provider, checks that the code on the page matches the terminal, and approves.

**4. Return to the terminal**

If the terminal shows **Signed in to Cloud gateway as** followed by the user's email address, the user confirms with **Yes, continue**. The terminal then shows **Connected to Cloud gateway**, and Claude Code downloads the organization's settings and restarts to apply them. If those settings include items Claude Code asks users to approve, such as a [Telemetry endpoint](/docs/government/config/settings#telemetry-endpoint), it shows a **Managed settings require approval** prompt the first time and whenever those settings change; **No** exits Claude Code. Unattended runs such as `claude -p` apply the settings without prompting.

A sign-in lasts until the organization's [Session idle timeout](/docs/government/config/settings#session-idle-timeout) or [Maximum session length](/docs/government/config/settings#maximum-session-length) is reached, and at most 30 days. It also ends when the user's account is deactivated or an administrator signs the user out. A new Claude Code sign-in by the same user while six are active ends the one closest to expiring (see [Sessions](/docs/government/account/sessions#how-long-sessions-last)). Claude Code then asks the user to sign in again, which they do with `/login` at the Claude Code prompt.

## Confirm it worked

Before the wider rollout, place the managed settings on one device, at the [location for the operating system](#deploy-the-settings), from an administrator account, then run these checks as an ordinary user.

**1. Check the sign-in screen**

Start `claude` in a terminal as a user who has not signed in, running `/login` at the Claude Code prompt if they have used Claude Code on the device before. The only sign-in option is the **Cloud gateway** screen showing your gateway address.

**2. Check that the env block arrived**

Before signing in, run `claude doctor` in a terminal. On the standard installer or an npm install it reports auto-updates as disabled by `CLAUDE_CODE_DISABLE_NONESSENTIAL_TRAFFIC`, which shows the `env` block reached Claude Code. (Homebrew, WinGet, and Linux package installs report updates as managed by the package manager instead.)

**3. Check the setting sources**

After sign-in, run `/status` inside Claude Code. **API provider** reads **Cloud gateway**, **Gateway URL** shows your gateway address, and **Setting sources** lists **Enterprise managed settings (remote)**.

**4. Check that organization settings arrived**

Change one visible setting under [Claude Code](/docs/government/config/settings#claude-code) on the **Config** page for a test organization, start a new Claude Code session as a member of it, and confirm the change took effect.

## Troubleshooting

| What you see | Likely cause | What to do |
| - | - | - |
| Claude Code offers claude.ai and Claude Console sign-in instead of the **Cloud gateway** screen | The managed settings did not reach Claude Code: wrong path, a Windows value under `HKEY_CURRENT_USER` or with another name, a misspelled key, or Claude Code was already running | Check the [location for the operating system](#deploy-the-settings), then exit and restart Claude Code |
| The **Cloud gateway** screen says `Gateway login is required by your organization's policy` | `forceLoginGatewayUrl` is missing or empty | Add the gateway address to the same managed settings and restart Claude Code |
| At sign-in, Claude Code shows `Login Error: Hostname/IP does not match certificate's altnames` | The proxy's address starts with `https://` and Claude Code is older than 2.1.307 | Update Claude Code, then have the user sign in again |
| Sign-in ends with `Could not verify the gateway's TLS certificate` | Claude Code doesn't trust the certificate's issuer, such as your TLS inspection | Add the issuer's root certificate to the device's [certificate store](https://code.claude.com/docs/en/network-config#ca-certificate-store), or to a bundle that [`NODE_EXTRA_CA_CERTS`](#before-sign-in) names in these managed settings, not where the message says, then restart Claude Code |
| Claude Code reports `Could not resolve gateway host`, or another connection error for the address shown | The address in `forceLoginGatewayUrl` is not the [gateway address](#the-managed-settings), or the device cannot reach it | Correct the address, or restore the device's route to the gateway over HTTPS on port 443, then restart Claude Code |
| `Unable to connect to Anthropic services` at first start, before any sign-in screen | `forceLoginMethod` and `forceLoginGatewayUrl` did not reach Claude Code from a system-level location | Check the [location for the operating system](#deploy-the-settings), then start Claude Code again |
| `claude doctor`, run before sign-in on the standard installer or an npm install, reports auto-updates as enabled | The `env` block did not reach Claude Code | Compare the deployed settings with the [sample managed settings](#the-managed-settings), then restart Claude Code |
| When it starts or right after sign-in, Claude Code exits with `Cloud gateway <address> refused managed settings for this account (403): Claude Code may not be enabled for your organization` | The **Claude Code** switch is off at a level that applies to the user (tenant, organization, or directory group) | Turn on the **Claude Code** switch under [Product availability](/docs/government/config/settings#product-availability) at that level (at the tenant level, **Reset to default** instead lets each organization's own switch decide), then have the user start Claude Code again. [**Compare config across levels**](/docs/government/config/overview#comparing-settings-across-levels) on the **Config** page shows which level turns it off |
| When it starts or right after sign-in, Claude Code exits with `Couldn't load settings from Cloud gateway <address>` | Claude Code could not reach the gateway, or could not apply the settings it sent (the rest of the message says which) | If the message says to check the network connection, confirm the device reaches the gateway over HTTPS on port 443, then have the user start Claude Code again. Otherwise, or if it persists, contact your Anthropic representative |
| In a session that was working, every request fails with a 403 error that says `Claude Code is not turned on for your organization` | The **Claude Code** switch was turned off while Claude Code was running | Turn the switch back on at the level that turned it off; the next request then succeeds |
| Before the user has signed in, Claude Code exits with `Administrator policy requires a Cloud gateway sign-in on this machine` | A credential from earlier use is present: `ANTHROPIC_API_KEY` or `ANTHROPIC_AUTH_TOKEN` in the environment, an `apiKeyHelper` in the user's settings, or a saved Claude Console key | Remove the variable or the `apiKeyHelper` entry, or have the user run `claude auth logout` in a terminal, then start `claude` and sign in |
| Claude Code says `TLS certificate changed since you connected` and asks the user to run `/login` | The gateway certificate was renewed, or your TLS inspection presents a different one | Confirm the new fingerprint with your Anthropic representative, or with the team that runs the inspection, send it to users, and have them run `/login` at the Claude Code prompt, accept it, and sign in again |
| Sign-in ends with `The gateway's TLS certificate changed during sign-in` | Your TLS inspection presented a different certificate later in the same sign-in | Have every inspecting appliance present the same certificate for the gateway's host on every connection, then have the user sign in again |

## Things to know

* Only a gateway sign-in delivers the organization's settings to the Claude Code command-line tool, which fetches them before each start and hourly while it runs. After a user signs in, the organization's settings replace the Claude Code policy in these managed settings, including hooks and permission rules. From these managed settings, Claude Code still reads the sign-in keys (`forceLoginMethod` and `forceLoginGatewayUrl`), any `env` variables the organization's settings leave unset, and the [keys Claude Code reads from every admin source](https://code.claude.com/docs/en/managed-settings#keys-read-from-every-admin-source).
* A cloud provider selected earlier in a user's environment or Claude Code settings, such as Amazon Bedrock, still applies whenever Claude Code has no gateway sign-in for the user, for example before the first sign-in or after one expires. Claude Code then uses that provider instead of requiring the gateway sign-in. Remove that provider selection from devices you set up for Claude for Government.
* After sign-in, the organization's settings turn off these six Claude Code settings wherever they are set: `apiKeyHelper`, `proxyAuthHelper`, `awsAuthRefresh`, `awsCredentialExport`, `gcpAuthRefresh`, and `otelHeadersHelper`. If your proxy needs `proxyAuthHelper`, raise it with your Anthropic representative before you deploy.
* To take a device out of this setup, have its users sign out with `claude auth logout` in a terminal, then remove the managed settings.
* With Claude for Government, the command-line tool has no access to Claude Code features that [require a claude.ai account](https://code.claude.com/docs/en/feature-availability#features-that-require-a-claude-subscription), such as cloud sessions, Remote Control, and cloud scheduled tasks. [Fast mode](https://code.claude.com/docs/en/fast-mode) isn't available either.
* Because these settings turn off background updates, distribute new versions through your software deployment tooling, or have users run `claude update` in a terminal (standard installer) or their package manager.